# commerce-builder (Claude Code plugin)

Six skills and four commands for building a shopping agent or a merchant agent on the packages
in this repo ([`../../README.md`](../../README.md)), or bringing one that exists onto them. Skills
and commands alike load when a conversation matches their description, and a command can also be
typed; the commands read the reference repo (this checkout, a local clone, or a fresh one) while
they run. The plugin runs no code of its own.

## Install

```bash
claude plugin marketplace add anthropics/commerce-agents     # or the path of a local clone
claude plugin install commerce-builder@claude-commerce-agents
```

## Commands

| Command | Does |
|---|---|
| [`/scaffold-commerce-agent`](commands/scaffold-commerce-agent.md) | Interviews you about your stack, plays the plan back, and scaffolds a shopping agent, a merchant agent, or both on the reference packages |
| [`/add-commerce-flow <flow>`](commands/add-commerce-flow.md) | Adds one shopping or merchant flow to an existing agent: copies its skill, wires the tools it calls, authors its first eval cases |
| [`/author-commerce-evals`](commands/author-commerce-evals.md) | Builds the eval suite: a runner, the first ten cases against your own catalog, and a replay gate for CI |
| [`/review-commerce-agent`](commands/review-commerce-agent.md) | Maps an agent you already run, compares it with the reference row by row, and converts the rows you pick |

The scaffold and the review write what they learned to your project's `CLAUDE.md` under
`## Commerce agent decision record`; the other two commands read that section instead of asking again.

## Skills

| Skill | Rules for |
|---|---|
| [`commerce-architecture`](skills/commerce-architecture/) | One model per conversation, the backend interface, and which layer (tool description, prompt, skill) a rule belongs in |
| [`commerce-prompt-caching`](skills/commerce-prompt-caching/) | Keeping the static prompt and tool list byte-stable, and checking that requests hit the cache |
| [`commerce-ui-tools`](skills/commerce-ui-tools/) | Presentation tools, server-side enrichment, the event stream, and adding a component |
| [`commerce-trust-safety`](skills/commerce-trust-safety/) | Fencing, provenance and caps, identity, gate state, memory writes, adversarial cases |
| [`commerce-evals`](skills/commerce-evals/) | The case shape, the scorers, hostile fixtures, and the run pattern |
| [`commerce-merchant-operations`](skills/commerce-merchant-operations/) | Staged changes, guardrails, host approval, metrics from tool results, and marketplace scoping |

## Path

1. `/scaffold-commerce-agent`, then wire the backend methods it stubbed; with an agent already
   running, `/review-commerce-agent` and the rows it converts.
2. `/add-commerce-flow` for each flow in your v1 index.
3. `/author-commerce-evals`, and re-record after every prompt, skill, or runtime change.
4. Deploy per [`../../docs/deployment.md`](../../docs/deployment.md).

Authentication, and the memory controls a deployment owes its users, are wired by the deployment;
[`../../docs/safety.md`](../../docs/safety.md) lists them. Where this plugin's text and the
reference code disagree, the code is right.
