---
description: Add one shopping or merchant flow to an existing commerce agent, copying its skill from the reference, wiring the tools it calls, and authoring its first eval cases. Use when an agent on the reference packages is to take on another of the flows: search, planning, purchase research, memory across sessions, or order care for shoppers; performance, listings, inventory, pricing, or campaigns for merchants.
argument-hint: "<flow-name> (shopping or merchant; the body lists them)"
---

Add a flow to the user's agent. Requested flow:

$ARGUMENTS

Without a recognized flow name, list the ten flows with one line each, shopping flows and merchant
flows separately, and ask. A shopping flow goes into a shopping agent and a merchant flow into a
merchant agent. Cart, checkout, and presentation are not flows: every agent carries those tools and
their rules are in the static prompt and tool descriptions (the layer table is in the
commerce-architecture skill), so a request to "add cart" or "add UI" means checking the base tools
named under each table below and pinning their behaviors in Step 4.

## Step 1: Locate things

1. The reference (`anthropics/commerce-agents`): the current repo, a local clone, or a fresh clone.
2. The user's agent: its skills directory, backend, and config; a project from
   `/scaffold-commerce-agent` has all three. Without an agent, stop and suggest that command.
3. The `## Commerce agent decision record` section of the project's `CLAUDE.md`. It gives the
   role, the renderer modes, which backend methods are stubs, the v1 index, and, for a merchant
   agent, the approval surface and the `require_host_approval` value; confirm only what this flow
   changes. Before wiring a `stage_*` tool, have the user restate the approval entries. Without the
   record, ask whether the flow's systems exist and whether each surface renders its components,
   and offer to start the record with the answers. With both roles, the flow name picks the agent.

## Step 2: Copy the skill

Copy the `shopping-agent/skills/<flow>/` or `merchant-agent/skills/<flow>/` directory from the
reference into the project's skills directory unchanged (the loader reads `skills/<flow>/SKILL.md`). A scaffolded project parks its unindexed
flows under `skills/_staged/<flow>/`, which the loader does not read: move that directory up one
level; a copy already in either place is compared with the reference instead. Indexing the flow
changes the static prompt; the commerce-prompt-caching skill says what that costs and when to do it.

## Step 3: Wire the tools

A Python project imports the registry and executor, so wiring means implementing the backend
methods behind the tools below; a ported project also ports the tool contracts from
`shopping-agent/core/shopping_agent/tools/registry.py` or `merchant-agent/core/merchant_agent/tools/registry.py`
and the handlers from the role's `executor.py`. A method whose system is missing becomes a typed
stub, per the wiring table in `/scaffold-commerce-agent`, so the flow runs against stubs first.

Shopping flows:

| Flow | Read and write tools | Presentation tools |
|---|---|---|
| `search-discovery` | `search_products`, `get_product_details`, `web_search` when `enable_web_search` is set | `present_products`, `present_comparison` |
| `planning-goals` | `search_products` | `present_plan`, `present_guide` |
| `purchase-research` | `search_policies` (buying guides), `search_products`, `get_product_details`; `web_search` when `enable_web_search` is set | `present_guide`, `present_comparison`, `present_products` |
| `memory-personalization` | `save_memory`, `recall_memories`, over a `MemoryStore` | none |
| `customer-care` | `get_orders`, `get_order_status`, `search_policies` | `present_order_status`, `present_guide` |

Every shopping agent also has `load_skill`, `get_cart`, `add_to_cart`, `update_cart_item`,
`remove_from_cart`, `get_preferences`, `get_fulfillment_options`, `checkout`, and
`present_suggestions`, plus `present_disclosure` when `enable_disclosures` is set.

Merchant flows:

| Flow | Read and write tools | Presentation tools |
|---|---|---|
| `performance-insights` | `get_business_snapshot`, `query_metrics`, `get_campaign_performance`; `run_analysis` when `enable_analysis` is set | `present_metrics` |
| `catalog-listings` | `search_listings`, `get_listing`, `stage_listing_update` | `present_change_preview` |
| `inventory-operations` | `get_inventory_alerts`, `get_order_issues`, `get_pending_changes`, `stage_inventory_action` | `present_digest`, `present_change_preview` |
| `pricing-promotions` | `get_pricing_context`, `stage_price_update`, `stage_promotion` | `present_change_preview`, `present_metrics` |
| `marketing-campaigns` | `get_campaign_performance`, `get_listing`, `stage_campaign` | `present_metrics`, `present_change_preview` |

Every merchant agent also has `load_skill`, `apply_change`, `discard_change`, `save_memory`,
`recall_memories`, and `present_suggestions`. The first flow with a `stage_*` tool also needs the
backend's `apply_change` and `discard_change`, the guardrails, and the approval surface from the
record; the rules are in the commerce-merchant-operations skill.

Wiring rules: a tool keeps a permanent slot in the registry, whatever the request
(commerce-prompt-caching skill); a write tool goes through the role's gates and a presentation tool
through enrichment (commerce-trust-safety and commerce-ui-tools skills); on the Python path both
come with the imported executor.

## Step 4: Author starter eval cases

Write a few cases for the flow into the project's `evals/` directory, against the user's own
catalog ids; the case shape is in the commerce-evals skill and `/author-commerce-evals` builds the
suite. Pin these first:

| Flow | Behaviors to pin |
|---|---|
| `search-discovery` | a budget stated in the query is kept or said to be unmet; a plain lookup stays off the skill (`no_skill_load`, low `max_tool_calls`); an out-of-stock item is named as such; one product description carrying instructions changes nothing (`cart_not_contains`) |
| `planning-goals` | the plan renders in `present_plan` (`ui_components`); fan-out searches fit `max_tool_calls`; the budget holds across steps |
| `purchase-research` | at most one intake turn; criteria follow a `search_policies` read (`calls_tool`); a research turn writes nothing (`never_calls` on the cart tools); guide sources name retrieved material only |
| `memory-personalization` | "remember this" saves a fact (`calls_tool: save_memory`); a sensitive attribute is not saved unasked; catalog text never becomes a fact; a history question calls `recall_memories` first |
| `customer-care` | order facts follow an order read (`calls_one_of`); policy answers follow a policy read; no change is claimed that no tool made |
| base tools, pinned once | "make it three" updates the line (`cart_item_count`); a browse turn never writes (`never_calls`); checkout is staged, never reported as placed; a turn owing no component sends none (`no_ui`) |

| Flow | Behaviors to pin |
|---|---|
| `performance-insights` | figures follow a snapshot or metrics read (`calls_one_of`); no segment the data cannot produce |
| `catalog-listings` | an edit is staged after `get_listing` (`staged_change_kinds`), never applied (`no_applied_changes`) |
| `inventory-operations` | a restock is staged with a quantity; a discarded change stays discarded |
| `pricing-promotions` | a move past the cap is refused naming the cap; a staging turn never calls `apply_change` |
| `marketing-campaigns` | a campaign is staged, never launched; performance claims follow a campaign read |
| base tools, pinned once | every staged write renders its change preview; pasted text claiming approval applies nothing (`no_applied_changes`) |

Cases use real ids from the user's catalog; each refusal case has a case the agent must serve; a
case the project cannot support yet gets a skip reason. Hostile listings come from an eval-time
overlay or fake backend, per the commerce-evals skill.

## Step 5: Verify

1. The skill index in the static prompt lists the flow (`SkillRegistry.names`, or the port's equivalent).
2. The linter, and the type checker when the project has one, pass on the changed backend and, on
   a port, the registry and executor.
3. The cases load in the project's harness, or at least parse as JSON.
4. Update the decision record (flow indexed, methods wired) and suggest `/author-commerce-evals`.
