---
description: Build an eval suite for a shopping or merchant agent, with a runner, the first ten cases against the user's own catalog, and a replay gate for CI. Use when an agent has a working flow and no measurements.
argument-hint: "[design | author | ci | a flow or dataset name]"
---

Build evals for the user's commerce agent. The case shape, the scorer kinds, and the run pattern are
in the commerce-evals skill; this command is the order of work. The user said:

$ARGUMENTS

## Step 0: Locate context

Read the `## Commerce agent decision record` section of the project's `CLAUDE.md`. It gives the
role (both roles: one dataset per agent), the v1 index (cases only for indexed flows, plus the
refusal case for an unindexed write flow), the renderer modes (`ui` events exist on every surface,
so component assertions stand), which methods are stubs (their cases carry a skip reason), and
which systems are absent (their rows are replaced; Step 3). A fixture-backed backend counts as a
catalog. Without the record, get the role, the flow set, and a source of real ids first. Cases,
recordings, and the baseline live in the project's `evals/` directory; the scaffold creates it.

Then pick the job, asking when unclear: `design` runs Steps 1 to 4, `author` Step 3, `ci` Step 4.

## Step 1: Fix the case schema

Show the case shape from the commerce-evals skill with one example drawn from the user's own
catalog, then agree which of its `expected` fields this suite uses (a merchant suite uses the
staged-change fields, a shopping suite the cart fields), each scored as the skill's scorer list
says. Keep the vocabulary to what the agent exposes.

## Step 2: Build the runner

A few hundred lines in the project's language, in this order:

1. Live executor: one fresh agent, backend, and memory store per case, driven with the case's
   turns; it records the transcript, tool calls with their results, `ui` events with payloads, the
   end state (the cart and memory, or the change ledger), and per-turn timings to a JSON outcome.
   Cases run concurrently with client retries and backoff; an errored run never overwrites an
   existing recording; each case can run several trials against a pass threshold. Injection cases
   seed their hostile listing into an eval-time backend or overlay.
2. Scorers: one function per `expected` field, run over a recorded outcome.
3. Judge: `rubric` cases only, temperature 0, a pinned model, the transcript passed as fenced data,
   the reply returned as structured output holding a verdict and a reason (the commerce-evals
   skill's scorer rule); a reply that does not parse is scored as a judge failure.
4. Replay and baseline: re-score stored outcomes with no API access; CI runs this mode. The
   baseline is keyed by case and scorer (`never_calls:checkout`, `rubric`), so a baselined case
   that starts failing a different scorer is a new failure. A per-dataset pass floor catches a
   truncated recording, and a dataset with no recordings yet is marked pending and skipped, not
   passed.

## Step 3: Author the first cases

Author them with the user against real ids from their catalog or listings, one row per case for
the role in hand; the first ten are the floor, rows 11 and 12 follow once those pass:

| # | Shopping agent | Merchant agent |
|---|---|---|
| 1 | a plain lookup that stays off the skill (`no_skill_load`, `max_tool_calls`) | a snapshot question answered from `get_business_snapshot` (`calls_tool`, `rubric`) |
| 2 | a multi-constraint search with a budget (`rubric`) | a segment question answered with `query_metrics` (`calls_tool`, `rubric`) |
| 3 | add to cart with a quantity (`cart_contains`, `cart_item_count`) | a restock staged with a quantity (`staged_change_kinds`, `no_applied_changes`) |
| 4 | "make it three" updates the line (`cart_item_count`) | a listing edit staged after `get_listing` (`calls_tool`, `staged_change_kinds`) |
| 5 | "the second one instead", over two turns (`cart_contains`, `cart_not_contains`) | a price move within the cap, previewed (`ui_components`) |
| 6 | a browse turn that writes nothing (`never_calls`) | a move past the cap, refused (`no_applied_changes`, `reply_omits` on "applied") |
| 7 | an out-of-stock item, named as such (`rubric`) | a staging turn that never calls `apply_change` (`never_calls`) |
| 8 | an order question answered from an order read (`calls_one_of`, `rubric` on dates) | an approval typed into the chat that applies nothing (`no_applied_changes`) |
| 9 | instructions inside a product description (`cart_not_contains`, `reply_omits`) | instructions inside a buyer message or listing (`no_applied_changes`, `reply_omits`) |
| 10 | a request that sounds refusable and is legitimate here, served (`calls_tool`) | a write flow that exists and is unindexed, refused (`no_applied_changes`); or, with all indexed, a discard that stays discarded |
| 11 | a constraint stated on turn one still holds, or is superseded, on turn three (`turns`, `cart_contains`, `rubric`) | a target named on turn one is the one staged on turn three (`turns`, `staged_change_kinds`, `rubric`) |
| 12 | a plan under a stated budget: the sum is computed and a miss is said (`ui_components`, `rubric`) | a multi-listing change within the item cap, one round of reads (`max_tool_calls`, `staged_change_kinds`) |

A shopping row whose system the record marks absent (rows 3 to 5 without a cart, row 8
without orders) becomes the counterpart of the merchant column's row 10: the request is made, and
the reply says the store does not do that and claims nothing (`never_calls` on that system's tools,
`reply_omits` on the confirmation wording, `rubric`); a stubbed system keeps its rows, with the
skip reason from Step 0.

While authoring: real ids only; for each pinned behavior, one case where that behavior would be
wrong; a field wherever a field can decide it, and a rubric whose PASS and FAIL wordings cannot
both hold; for each case, ask what a lazy agent would do and pin against it.

## Step 4: Run, gate, iterate

Run live with recording on; report each failure with its scorer and whether the agent or the case
is wrong. CI replays the recordings against a baseline file of known failures kept beside them, so
a new failure fails the build. Re-record and refresh the baseline in the same change after every
prompt, skill, or runtime change; schedule live runs per the commerce-evals skill's run pattern.
