---
description: Map a shopping or merchant agent the user already runs or is building, compare it with the reference row by row, and convert the rows the user picks. Use when an existing commerce agent, assistant, or chatbot is to be reviewed, or its latency, cost, UI, or safety brought in line, rather than a new one started.
argument-hint: "[where the agent's code is, and what prompted the review, if known]"
---

Review the user's commerce agent against the `anthropics/commerce-agents` reference. The user said:

$ARGUMENTS

Steps 1 to 3 map the agent, write the decision record, and produce the conversion table; a review
alone ends there. Step 4 converts the rows the user picks. Without an agent to read, stop and
suggest `/scaffold-commerce-agent`.

## Step 1: Map the agent

The reference is the current repo when `shopping-agent/core/shopping_agent/backend.py` exists,
else a clone; the agent is the path in $ARGUMENTS, else the code that builds the model request.
Fill in one line per row below with the file and line that shows it; comparing is Step 3.

| Row | What to find |
|---|---|
| Loop | Who owns a conversation: one model, a router in front, or a hand-off; what state crosses a hop |
| Rules | Where each rule lives: system text, per-request template, retrieved document, or tool description; how a procedure reaches the model |
| Tools | The list; what each returns, reshaped or passed through; whether any places an order, charges, or applies a change |
| Request | Which of system text, tools, and messages vary within a conversation; where the cache marks are; what turn two's usage reports |
| Content | What catalog, review, policy, message, memory, or web text reaches the model; what is done to it first |
| Writes | What id a write accepts and what caps it; on a merchant agent, who applies a change and how the code knows |
| Figures | What ties a policy answer, an order fact, or a metric to a read: a prompt sentence or code |
| UI | How a component reaches the frontend: parsed text, structured output, or a tool call; who fills its values |
| Sessions | Where the principal is bound; what a request carries; what is kept between requests and where; what is remembered across sessions and what filters it |
| Evals | What runs before a prompt or tool change ships, and what it grades |

Present the map in chat before going on.

## Step 2: Write the record

Write the map into the project's `CLAUDE.md` under `## Commerce agent decision record`, with the
fields `/scaffold-commerce-agent` writes: role, language, path and shell, systems behind each
backend method, identity and credentials, sessions, marketplace posture, surfaces and renderer
modes, checkout handoff (shopping), approval surface and `require_host_approval` (merchant),
flows covered, memory. `/add-commerce-flow` and `/author-commerce-evals` read it. Record the auth
mechanism, never a credential.

## Step 3: The conversion table

One line per map row, from the table below plus what the change touches in this agent; a row that
already matches says so. The patterns:

| Found | Reference | Skill; module |
|---|---|---|
| A router or one agent per domain | One model per conversation; procedures as skills | commerce-architecture; `stream_turn` in the role's `orchestrator.py`, `SkillRegistry` in `commerce_common/skills.py`, the role's `skills/` |
| A most-turns rule in a skill; one tool's rule in the prompt | Each rule at the layer matching how often it applies | commerce-architecture, the layer table; `build_static_system` in the role's `prompt.py`, `build_tools` in `tools/registry.py` |
| Thin tools; results passed through | One method per system, typed results; nothing charges | commerce-architecture; the role's `backend.py`, `tools/registry.py` |
| System text or tools built per request; no cache reads on turn two | Static text and tools built once per process; a context message per turn; append-only history; three cache marks | commerce-prompt-caching; `commerce_common/prompt_assembly.py`, `build_dynamic_context` in the role's `prompt.py`, the byte test in `tests/test_role_registries.py` |
| Third-party text read as-is | Sanitized, fenced, capped | commerce-trust-safety 1–4; `Fence` in `commerce_common/fencing.py`, the role's `fencing.py` |
| A write takes any id; caps in prompt text | Seen ids, caps, and a lock in code; held calls name the gate | commerce-trust-safety 5–9 and 16; the role's `gates.py`, the state model in `types.py` |
| Figures, terms, or order facts stated without a read | A prompt rule ties each to a tool result in this conversation; eval cases grade it | `build_static_system` in the role's `prompt.py`; commerce-evals |
| Components parsed out of text | A tool per component, filled on the server, one `ui` event each | commerce-ui-tools; `commerce_common/presentation.py`, the role's `enrichment.py` and `tools/presentation.py`, `examples/web-shared/protocol.ts` |
| A user id in the request; state rebuilt per request | Principal bound at session start; state saved with the session | commerce-trust-safety 8 and 10; `examples/demo_common/sessions.py` |
| Facts remembered without a filter | Schema-validated facts through one write filter | commerce-trust-safety 12–15; `commerce_common/memory.py` |
| Merchant writes applied by the model | Staged; guardrails; applied on the host's mark | commerce-merchant-operations; `merchant_agent/changes.py`, `merchant_agent/gates.py` |
| No suite, or whole-conversation cases | Constructed state, one turn, code graders, a replay gate | commerce-evals; `/author-commerce-evals` |

Order the rows: the evals row comes first when it applies, since it measures the rest; the request
row comes early, because it is config and assembly code and shows in the next turn's usage; the
loop row is the largest and comes last. Present the table and stop; ask which rows to convert.

## Step 4: Convert a row

Before the first code row, the agent's existing service calls become a `StorefrontBackend` or
`MerchantBackend` subclass; that lets the rows land one at a time. On Python a row's module is imported from the
reference package and the agent's own retired; in another language it is ported under the same
name, as `/scaffold-commerce-agent` lays out. Skills are copied unchanged. After each row the eval
suite runs, turn two shows cache reads (commerce-prompt-caching says where), and the record is
updated. A flow the agent lacks is `/add-commerce-flow`.
