---
description: Interview the user about their stack, play the plan back, and scaffold a shopping agent, a merchant agent, or both on the reference packages. Use when a shopping or merchant agent, assistant, or chatbot is being started; one that exists already is /review-commerce-agent.
argument-hint: "[what is being built: the role and the domain, if known]"
---

Scaffold a commerce agent on the `anthropics/commerce-agents` packages. The shopping agent serves
a customer over a `StorefrontBackend`; the merchant agent serves an operator over a
`MerchantBackend`, and each of its writes is a staged change the host applies. The user said:

$ARGUMENTS

Ask for the role first when that leaves it open: it selects Step 1's reads and how often Step 3
runs.

## Step 1: Locate the reference and read it

1. The current repo is the reference when `shopping-agent/core/shopping_agent/backend.py` exists;
   otherwise use a local clone, or clone `https://github.com/anthropics/commerce-agents.git` under
   `/tmp`. Note the tag or commit for Step 2b.
2. Read these before writing code. The prototype lane (Step 2) needs only the role's `backend.py`,
   `types.py`, `config.py`, and mock, plus `docs/backends.md` and
   `examples/retail/api/agent_config.py`.
   - `commerce-common/commerce_common/__init__.py`, then `fencing.py`, `execution.py`,
     `presentation.py`, `prompt_assembly.py`, `memory.py`, and `streaming.py`;
     `examples/demo_common/host.py` and `sessions.py`; `examples/retail/api/main.py` and
     `agent_config.py`.
   - In `shopping-agent/core/shopping_agent/` or `merchant-agent/core/merchant_agent/`:
     `backend.py`, `config.py`, `prompt.py`, `tools/registry.py`, `gates.py`,
     `executor.py`, and the merchant's `changes.py`; `ShoppingAgent` or `MerchantAgent` in the
     role's `runtime-messages-api/*/orchestrator.py`; the role's five flows in `skills/`.
   - Shopping agent: `examples/demo_common/storefront.py`; `MockRetail` in
     `examples/retail/api/mock_retail.py`. Merchant agent: `examples/demo_common/merchant.py`;
     `examples/retail/api/merchant.py` and `MockRetailMerchant` in `mock_merchant.py`;
     `merchant-agent/managed-agents/scheduled-digest/run_morning_digest.py` when question 3
     answers "scheduled".

## Step 2: Interview

Ask everything in one message, prefilled from $ARGUMENTS and the repo, saying what you inferred.
A skipped question takes the default in parentheses, listed as an assumption in Step 2b. Prototype
lane (the user says prototype or demo): ask 1, 2, and 10 plus where the data is (a CSV or JSON
export is an answer); default the rest, with the console as the shell.

1. Role: shopping agent, merchant agent, or both. Both means two sibling modules, each with its
   own backend, config, skills directory, and sessions; one process may mount both, as
   `examples/retail/api/main.py` does.
2. Language: Python imports the packages; any other language ports them. (Default: the repo's.)
3. Where the agent runs (its own service, a router in an existing app, serverless, a scheduled
   job) and on which path (the Messages API runtime, the Agent SDK, Managed Agents). On the
   Messages API path, how the app keeps a session today: the store, its key, how a request carries
   it, what expires it. (Default: its own service on the Messages API runtime, over the reference's
   in-memory store, with a TODO naming the app's.)
4. How requests reach the model: the Anthropic API, a cloud platform (`docs/deployment.md` gives
   the client class and model ids), or a gateway, which must serve `/v1/messages` with streaming.
   (Default: the Anthropic API.)
5. Systems, one per backend method. Shopping: catalog and search, cart, orders, profile, policy
   content, fulfillment. Merchant: metrics, listings, inventory and order issues, pricing,
   campaigns. Each is live, sandbox, not wired yet, or absent (the business has no such system:
   a referral surface has no cart, a venue has no restocks). (Default: not wired yet; a data
   export makes the backend fixture-backed.)
6. Identity: how a caller is authenticated and where the user or merchant id lives, per surface.
   Credentials: how the backend authenticates to each system in question 5 (a service credential,
   or a user token your gateway exchanges), which the host resolves from the session and the
   backend attaches server-side. Time zone: the user's, if requests name times. A flow with a fixed
   step order (verify, then credit check, then submit) keeps its state in the backend and refuses
   an out-of-order call. Record whether a principal can be a guest; a guest who signs in starts a
   new session. (Default: a fixed development principal bound at session start, with a TODO
   naming the future source; memory-personalization stays unindexed until a real principal
   exists; the server's clock.)
7. Posture: a single store; a marketplace, where third parties author the listings; or a referral
   surface, which lists other sellers' offers and hands the customer off to buy, owning no cart,
   payment, or order lifecycle (question 5 marks those absent, which removes `checkout` with the
   cart; the handoff is the deployment's own presentation extension). (Default: single store.)
8. Merchant agent: the approval surface (a portal button, a console prompt, a review queue, or
   none yet), which becomes `MerchantAgentConfig.approval_surface`; and who enforces approval.
   With `require_host_approval=True`, `apply_change` succeeds only for a change the surface
   marked approved, whatever is typed in chat. With `False`, a per-change approval in chat is the
   approval and only the model enforces it; choose it after running the evals on the model you
   ship. Say both and let the user choose. (Default: none yet, pending; `require_host_approval=True`.)
9. Surfaces: a UI, a text-only channel, a console, or headless. Each gets a renderer mode in the
   record: `components` when it renders `ui` events, `text` when the shell formats each payload as
   text. For a UI: what renders it, and which of the role's components already have a card.
   Shopping agent: what completes the purchase after the `checkout` card: the app's own checkout
   route, the platform's hosted checkout URL (`docs/backends.md` says when), or one handoff per
   seller on a marketplace; and where that URL comes from (`StorefrontBackend.checkout_handoff`,
   or the host at render time).
   (Default: one UI, `components`, no existing cards, the checkout handoff recorded as a TODO.)
10. Domain: what they sell or operate, and the nearest directory under `examples/`. Sets
    `domain_search_notes` and `domain_rules` in Step 3. Then the catalog's shape, per
    `docs/backends.md`: (a) whether anything is sold with options (size, color, tier), how the
    platform models it (parent and child records, rows linked by a group key, or a product shell
    with variants), and the largest family's variant count; (b) whether a price depends on the
    request (dates, a store, an account), and whether one item comes from several sellers; (c) merchant
    agent: which of traffic, conversion, average order value, unit cost, campaign spend or
    revenue, stock alerts, and order issues the platform cannot supply, and how far back its
    order history goes. (Default: no options, one price per item, every figure available.)
11. v1 flows: the role's five, one line each with the tools it calls (the tables in
    `/add-commerce-flow`). A flow whose tools sit on a system that is not wired or absent
    stays unindexed (purchase-research opens with `search_policies`; customer-care needs orders
    and policy content). (Default: all five copied and indexed; a smaller v1 copies all five and
    indexes the subset.)
12. Memory in v1 sets `enable_memory`; `memory_retention_days` and `memory_blocked_patterns`
    (`BaseAgentConfig`, `commerce-common/commerce_common/config.py`) keep their defaults unless the
    user names values. (Default: on.)

Do not ask about scale, cost, or model tier; the config defaults hold until evals say otherwise.

## Step 2b: Plan back and record

Play the plan back in one message and get a yes before writing code:

- Role(s); with both, each line below appears once per agent.
- Layout: packages imported or ported, the module name and location, how it joins lint and tests.
- Shell and client: the shape from Step 3, the client class, the model ids.
- Identity binding per surface.
- Backend methods: live, sandbox, fixture, stub (to be wired), or absent; which config switch turns
  off each absent system, and which tools each stub leaves answering "unavailable" (Step 3's table).
- Sessions: the store the record joins and where it is written back (request end and stream end).
- Posture (single store, marketplace, referral); per surface, the renderer mode and, for a UI,
  the component table from Step 3 (each component: its existing card, or a new one); the
  checkout handoff.
- v1 index: flows indexed; flows copied and unindexed, with the reason.
- Gates: fencing, provenance, caps, the prompt-stability test; merchant agent:
  guardrails, host approval, and the approval surface.
- Assumptions taken for skipped questions; the reference tag or commit, and where the clone lives,
  since the hosted path reads `managed-agents/` and `scripts/deploy_managed_agent.sh` from it.

Name the skill behind each line where one applies. On yes, write the plan into the project's
`CLAUDE.md` under `## Commerce agent decision record` (a subsection per agent when both), with
`domain_search_notes` and `domain_rules`; record the auth mechanism and the principal's
source, never a credential. `/add-commerce-flow` and `/author-commerce-evals` read this section;
update it when a decision changes.

## Step 3: Scaffold

**Python.** In the project's virtualenv, `pip install -r requirements.txt` from the reference's
root installs its seven packages and their pinned dependencies. The project's own `requirements.txt`
pins them at the recorded ref (`git+https://github.com/anthropics/commerce-agents@<ref>#subdirectory=<PACKAGE_DIR>`
for `commerce-common` and the role's `core` and runtime directories) or vendors them; never an
editable path. The project holds its backend (a
`StorefrontBackend` or `MerchantBackend` subclass), its config (`ShoppingAgentConfig` or
`MerchantAgentConfig`), a copy of the role's `skills/`, its own `evals/` and `tests/`, and a shell,
in a directory named as an importable module; prompt, tools, gates, and executor are imported.
Construct `ShoppingAgent` or `MerchantAgent` with `backend=`, `skills_dir=` or `skills=`,
`config=`, `client=`, and a `memory_store=` from `commerce-common/commerce_common/memory.py`.
Flows outside the v1 index are parked under `skills/_staged/`: `load_skills` in
`commerce-common/commerce_common/skills.py` reads direct children only, and `/add-commerce-flow`
moves a flow back up.

**Shells.** A service copies `examples/demo_common/sessions.py` and `build_app`,
`append_user_turn`, and `stream_turn` from `host.py`. Question 3's store goes behind a
`SessionStore` subclass overriding the six storage methods (`read_state`, `write_state`,
`read_messages`, `write_messages`, `delete`, `session_ids_for_user`); `write_state` is a
compare-and-set on the version; expiry is the store's. The request dependency writes the record
back when the request ends and `stream_turn` when the stream ends, so routes do not call `save`;
code holding a record outside a request (a fan-out, seeding) calls it itself. `storefront.py` and
`merchant.py` stay in the reference; most of each serves the demo web apps. The service writes its
own routes: session start, passing question 6's principal to `SessionStore.start` (the line that
authentication replaces); chat, streaming the turn's `AgentEvent`s through `to_sse`; memory, via
`install_memory_routes` in `demo_common/memory.py`; merchant agent, apply and discard, as
`change_action` does. A buffered shell returns one turn's events, less `ui_partial`, in one
response, and a channel posts it; the console prints each `ui` event as a labeled block; a
scheduled shell follows `run_morning_digest.py`. The Agent SDK path uses the role's
`make_options`; Managed Agents, the role's `managed-agents/` directory and
`scripts/deploy_managed_agent.sh`. The reference `SessionStore`, the mock backends' carts, and
`ChangeLedger` live in one process's memory: run one worker until question 3's store, the real
cart service, and a change store replace them, since a second worker silently splits sessions
and carts between processes. Pass the user's IANA `timezone` (or an aware `now`) on the
session context; the example host's `datetime.now()` is the server's clock.

**UI.** The app renders the event stream: `examples/web-shared/protocol.ts` mirrors the event list
in `commerce_common/streaming.py`, and `turn.ts` shows a `ui_partial` replaced by its `ui`. Write
the surface's component table into the record, one row per component in the role's
`PRESENTATION_COMPONENTS` (`enrichment.py`; the payload model in `tools/presentation.py` is the
card's props): the existing card from question 9, or a new one; `present_suggestions` renders as chips on
the composer. Shopping agent: the `checkout` card hands off to question 9's answer (a route, a hosted checkout URL,
or a per-seller handoff), a stub with a TODO until then. A project without a frontend starts from the `examples/retail/` web apps over
`examples/web-shared/` (`npm ci` in `examples/`).

**Fixture-backed backend.** With an export and no systems, write the backend as `MockRetail` and
`MockRetailMerchant` are written, loading the export where they load
`examples/demo_common/storefront_fixtures.py` or `merchant_fixtures.py`; index the flows the data
supports and record "fixture-backed".

**Other languages.** Port module by module and keep the names; an unprefixed file is the role's:

```
<agent>/
  config, prompt        config.py, prompt.py, commerce_common/prompt_assembly.py
  backend               backend.py
  tools                 tools/registry.py, in the same order
  fencing               commerce_common/fencing.py, fencing.py
  gates                 gates.py
  presentation          commerce_common/presentation.py, enrichment.py
  executor, streaming   commerce_common/execution.py, commerce_common/streaming.py, executor.py
  changes               changes.py (merchant agent)
skills/  evals/  tests/
```

Port `test_prompt.py` and `test_gates.py` from the role's `core/tests/` (fixtures in the repo-root
`conftest.py`), `commerce-common/tests/test_fencing.py`, and `FakeClient` from
`commerce-common/commerce_common/testing.py`; decide whether the port emits `ui_partial`
(`parse_partial_json` in `streaming.py`).

**Rules for the generated code.**

- Write the backend first, one method per system from question 5, typed against the real API
  shapes and wired by this table:

  | System | Flow indexed | Method and config |
  |---|---|---|
  | absent | no | the config switch goes off (`enable_cart`, `enable_orders`, `enable_policies`, `enable_fulfillment` on `ShoppingAgentConfig`; `enable_listing_edits`, `enable_inventory`, `enable_pricing`, `enable_campaigns` on `MerchantAgentConfig`), which removes that system's tools and prompt lines on every path; the method raises `NotImplementedError` so nothing calls it by accident |
  | not yet wired | no | the switch stays on; shopping: raises, and the executor answers that the tool is temporarily unavailable; merchant: raises `ChangeNotApplicable` naming the system |
  | live or sandbox | yes | calls the system |
  | live | no | reads call the system; merchant `stage_*` methods raise `ChangeNotApplicable` |

  Each stub carries a TODO. A raise reaches the model as the executor's `unavailable_text` unless
  `domain_error` (`BaseToolExecutor`, `commerce-common/commerce_common/execution.py`) maps it:
  `ShoppingToolExecutor` maps `NotOffered` (`shopping_agent/backend.py`, for one item or seller
  the store does not serve while the system itself is on) and `MerchantToolExecutor` maps
  `ChangeNotApplicable` (`merchant_agent/changes.py`); a port or an executor subclass maps its
  own there and is passed as `executor_class=` to the agent, the SDK toolset, or `build_server`.
  A read that needs a signed-in customer on an anonymous session (order history for a guest) is
  such a case: the backend raises its own exception and `domain_error` tells the model to ask the
  customer to sign in.
- Ids are opaque strings passed through unchanged, so a platform's global ids (which may contain
  `/` or `:`) serve as product, listing, variant, and change ids. A write the platform
  deduplicates takes an idempotency key derived from the session id and a hash of the cart lines.
- From answer 10a: the backend's `get_product_details` (and `get_listing`) returns a family with
  `options` and its `variants`, each with `option_values` and `variant_of`, mapped from the
  platform's model by the table in `docs/backends.md`. Its docstring states which platform
  object became which shape and which id a one-variant product carries. `add_to_cart` raises
  `Unavailable` for an out-of-stock variant, naming in-stock siblings, and a family past the
  size limit is split by its leading option. From 10b: a request-dependent price states its context
  in `attributes` and the dimension goes in `domain_search_notes`; several sellers per item means
  the backend returns the offer it would sell. From 10c: each figure the platform lacks is
  returned as `None` with a `note` (never zero); alerts and issues the platform has no object for
  are derived from stock and orders, or returned empty with a `note`; store-wide gaps go in a
  `limitations` list of `DataLimitation` in `get_merchant_context`. Each of these lands in the decision record.
- Domain search dimensions go in `SearchFilters.attributes`, described in `domain_search_notes`,
  and a price that depends on a date or an account says so in `Product.attributes`;
  the schema stays as it is.
- Shopping agent: the domain's own conduct rules go in `domain_rules`, one prompt bullet each
  (the travel, telecom, and entertainment examples set them). Merchant agent: extend the guardrail
  tuples `protected_fields`, `price_bearing_fields`, and `listing_update_blocked_fields`; assigning
  a tuple replaces the defaults.
- Merchant agent: the config carries question 8's `require_host_approval` and
  `approval_surface`, and the record states who enforces approval. With host approval, host code
  sets the mark, as `change_action` does (commerce-merchant-operations skill); `apply_change` in
  the backend performs the platform write either way.
- No payment or order-placement code: `checkout` renders the cart for the host's own flow.
- Fencing and provenance come with the imported executor and runtime and stay on
  (commerce-trust-safety skill, identity included).
- Skills are copied unchanged; prompt, tools, and index are built once per process
  (commerce-architecture skill for the layer table, commerce-prompt-caching for the cache rules).
- A surface that cannot render components keeps the presentation tools (commerce-ui-tools skill)
  and formats each payload, `present_suggestions` included, as text.

## Step 4: Verify and hand off

1. Run the project's linter on the generated code, and its type checker when it has one.
2. Construct the agent with the stub backend and `FakeClient([text_message("hello")])` from
   `commerce_common.testing`, send one message, and assert a `text_delta` event comes back. On a
   service, send it through the chat route and load the session again: the transcript holds
   the turn, which proves question 3's store.
3. With credentials for question 4's platform, run one turn on the real client and show the reply.
4. Grep the shell: after session start, requests carry the session id alone; no request field or
   tool argument names a user, merchant, or operator (commerce-trust-safety rule 10).
5. Print what to do next:
   - commit the scaffold with the decision record;
   - confirm `requirements.txt` pins the packages at the recorded ref or vendors them;
   - wire each stub from question 5, the session store, and the checkout handoff left as TODOs;
   - `/add-commerce-flow` with `search-discovery` or `performance-insights`, then
     `/author-commerce-evals` once a flow works;
   - read the reference's `docs/deployment.md` and `docs/safety.md` before exposing the agent.


Both agents: repeat 1 to 4 per agent.
