---
name: commerce-architecture
description: How the reference commerce agents of either role are structured, covering the loop, where each rule lives, skills, the backend interface, delegates, and model fields. Load when designing or reviewing the structure of a shopping or merchant agent.
---

# Commerce agent architecture

Paths are in the reference repo: `commerce_common/` is `commerce-common/commerce_common/`, `shopping_agent/` is
`shopping-agent/core/shopping_agent/`, `merchant_agent/` is `merchant-agent/core/merchant_agent/`, and the runtimes are
`shopping-agent/runtime-messages-api/shopping_agent_runtime/` and `merchant-agent/runtime-messages-api/merchant_agent_runtime/`.

## One loop

- One model owns the conversation. A turn is `ShoppingAgent.stream_turn` or `MerchantAgent.stream_turn` (each
  runtime's `orchestrator.py`): the model reads the cached prompt, calls tools (one round's calls run
  concurrently), and ends with text plus presentation calls. There is no router, classifier, or hand-off.
- Every call on every path runs through the role executor (`ShoppingToolExecutor` in `shopping_agent/executor.py`,
  `MerchantToolExecutor` in `merchant_agent/executor.py`) over `BaseToolExecutor` in `commerce_common/execution.py`.
  The Messages API runtime, the Agent SDK toolset, and the MCP server call the same `execute`, which never raises;
  after `max_tool_iterations` rounds (`commerce_common/config.py`) the runtime forces a round without tools.

## Where a rule lives

| A rule that applies | Lives in | Reference |
|---|---|---|
| While one call's arguments are being filled in | That tool's description | `build_tools` in each role's `tools/registry.py` |
| On most turns: cart and checkout, the staged-write contract, presentation grammar, tool order, trust rules | The static prompt | `build_static_system` in each role's `prompt.py` |
| On the minority of requests that need a multi-step procedure | A skill, loaded on demand | `shopping-agent/skills/`, `merchant-agent/skills/` |

A rule the core journey needs on most conversations moves a layer down. This table is the one statement of the layering.

## Skills

- A skill is a directory holding `SKILL.md`: frontmatter `name` and `description`, then the body (`parse_skill_md`
  in `commerce_common/skills.py`). The description names the request class; it carries no sample utterances.
- The static prompt carries the index alone (`SkillRegistry.index_block`, sorted by name) and `load_skill` returns
  one body (`_load_skill` in `commerce_common/execution.py`). On the Agent SDK, `ensure_project_skills` links the
  same directories into `.claude/skills/` and `SKILL_TOOL_ADAPTER` points the model at the SDK's `Skill` tool
  (`commerce_common/agent_sdk.py`); the hosted manifests list the directories under `skills[]` in `agent.yaml`.

## The backend interface

A deployment implements one abstract class per role; nothing else reaches its systems.

- `StorefrontBackend` (`shopping_agent/backend.py`): 11 abstract methods, catalog (2), cart (4), preferences (1),
  orders (2), policies (1), fulfillment (1); `get_account_context`, `get_disclosure`, and `checkout_handoff` have defaults. No method
  places an order or moves money; `checkout_handoff` names where payment happens (a hosted checkout URL, or one per seller) and the host renders it.
- `MerchantBackend` (`merchant_agent/backend.py`): 16 abstract methods, reads (8: performance 3, catalog 2,
  inventory and order health 2, pricing 1) and the change lifecycle (8: five `stage_*`, `get_pending_changes`,
  `apply_change`, `discard_change`); `execute_analysis_query`, `get_analysis_schema`, `get_merchant_context` have defaults.
- A product or listing sold by size, color, or tier is a family record carrying `options`, its variants each a
  record with `option_values` and `variant_of`; the cart and price or restock writes take a variant's id and the
  gates hold a family's. `docs/backends.md` has the mapping from common catalog models and what to return for a figure
  the platform cannot supply.
- Eligibility, pricing, inventory, and quantity rules are enforced in the backend; the gates check provenance and
  caps (commerce-trust-safety). Everything a backend returns is fenced before the model reads it.
- A system that is not wired yet is a method that fails (merchant methods raise `ChangeNotApplicable` from
  `merchant_agent/changes.py`); the tool stays registered, so prompt bytes do not change. A system the business
  does not have at all is absent: an `enable_*` switch on the role's config turned off, which removes its tools
  (`absent_tools()`) and prompt lines on all three paths, and the executor refuses those names;
  the skills that need it are parked under `skills/_staged/`, and the bytes are then fixed for that deployment. `NotOffered` (`shopping_agent/backend.py`) is the narrower signal:
  one item or seller the store does not serve while the system itself is on.
- `executor_class=` on `ShoppingAgent` / `MerchantAgent`, the SDK toolsets, and the MCP servers' `build_server`
  takes a subclass of the role's executor for a deployment's own `domain_error` mapping or result wording.

## Delegates

A second model call takes one shape: a `DelegateExtension` (`commerce_common/delegation.py`). It receives a brief
and the handles in `DelegationContext`, never the conversation or the executor; it returns one result validated
against `result_model`; it cannot write, present, or call a delegate; `_run_delegate` in `commerce_common/execution.py`
caps its calls per turn at `max_delegate_calls_per_turn`. `MerchantAgent` takes `extra_delegates`, and its
built-in instance is `run_analysis` (commerce-merchant-operations). `ShoppingAgent` registers none.

## Model fields

`model` runs the turn loop and `memory_model` the post-turn extraction (`BaseAgentConfig` in `commerce_common/config.py`);
`analysis_model` runs the delegate, and `None` means `model` (`MerchantAgentConfig` in `merchant_agent/config.py`). The
SDK runtimes copy `config.model` and `thinking_effort` into the options; the manifests set `model.id` and `model.effort`.
Choose the values with your own evals.

## Do not

- Vary `tools[]` or the static prompt by request (commerce-prompt-caching).
- Put a most-turns rule in a skill, or a one-tool rule in the prompt.
- Enforce a cap or a permission in prompt text alone; it belongs in the executor or the backend.
- Let the model author a price, a figure, or a term; components are joined from server records (commerce-ui-tools).
- Add a domain tool to a core package; a vertical adds UI through `PresentationExtension` and keeps the rest in its own code.
