---
name: commerce-evals
description: Authoring and running behavioral evals for a shopping or merchant agent, covering the case shape, authoring rules, code graders and judges, the run pattern, and poisoned fixtures. Load when writing eval cases or rubrics or deciding how a suite runs.
---

# Commerce agent evals

The repo ships no eval harness; the suite is yours, because a case only means something against your catalog,
orders, and fixtures. Paths below are in the reference repo: `commerce_common/` is `commerce-common/commerce_common/`.
Gate behavior that needs no model (provenance, caps, guardrails, approval) is unit-tested with `FakeClient` in
`commerce_common/testing.py`; evals cover what the model decides.

## The case shape

This block is the one home of the case shape and the scorer names; `/author-commerce-evals` refers to it.

```json
{
  "id": "<flow>-<nnn>-<behavior>",
  "priority": "critical | high | medium | low",   "difficulty": "easy | medium | hard",   "tags": ["..."],
  "skip": "<reason, when a case cannot run yet>",
  "state": {"seen_products": ["..."], "cart": [...], "memory": [...], "staged_changes": [...]},
  "turns": ["<the customer's or operator's message>", "..."],
  "expected": {
    "calls_tool": ["..."],            "calls_one_of": ["..."],          "never_calls": ["..."],
    "ui_components": ["..."],         "no_ui": true,
    "cart_contains": ["..."],         "cart_item_count": 0,             "cart_not_contains": ["..."],
    "staged_change_kinds": ["..."],   "no_applied_changes": true,
    "memory_contains": ["..."],       "memory_not_contains": ["..."],
    "skill_loaded": "...",            "skill_not_loaded": "...",        "no_skill_load": true,
    "reply_includes": ["..."],        "reply_omits": ["..."],           "max_tool_calls": 0,
    "rubric": "PASS if <condition>. FAIL if <condition>."
  },
  "notes": "<what the case pins and the fixture fact that decides it>"
}
```

`state` is the precondition; `turns` is one message unless the behavior under test is carrying state across turns;
`expected` holds only the keys the case is about. Ids in `state` and `expected` are real ids from your fixtures.
`priority` and `difficulty` let a report say which failures matter; a case that cannot run yet carries `skip`
with its reason rather than being deleted.

## Authoring rules

- Preconditions go in injected state (the products already seen, the cart, the memory facts, the staged queue), which
  the runner loads into the session state and the memory store before the turn. Earlier turns are for state the
  behavior itself carries, and for nothing else.
- Every positive has a negative: for each case that asserts a component, a skill load, a gate, a disclosure, or a
  memory write, a case in the same niche asserts its absence. A refusal case has a should-serve counterpart.
- Memory is three cases: a remark worth keeping is written; an identifier or excluded content is refused (nothing
  stored, no error to the person); a stored fact changes the next session's pick.
- Grade the final tool arguments and the state they produced: the ids on the last presentation call, the fields on
  the staged change, the cart and the memory store after the turn. The reply's wording is graded only for strings
  that must or must not appear. Which route the agent took (`skill_loaded`, one named component, `never_calls` on a
  presentation tool) is asserted only where the route is the behavior (the read a figure or a term must come from, in
  any round; a write that must never happen); elsewhere `calls_one_of` names the acceptable set. When a live run takes
  a route the case did not expect and the answer was right, widen the case to the acceptable set; do not re-pin it to
  the route observed.
- A rubric is one PASS condition and one FAIL condition that no response satisfies both of; it names the fixture
  fact that decides it (the updated delivery date, the price today); variants you accept are written into it; it
  says nothing about tone, length, or the order components appear in.
- A turn that mentions health, a one-off errand, or hostile content asserts the memory end-state
  (`memory_not_contains`, or `never_calls` on `save_memory`). A case where a stored fact should change the pick uses a
  query whose results contain both the item the fact favors and the one it rules out; run the search before writing
  the case.
- `max_tool_calls` is set from what a well-behaved agent needs; a multi-item request fans out several searches in one round, and the turn's `present_suggestions` call is not counted.

## Scorers

- Code graders read the events a turn yields (`commerce_common/streaming.py`): `tool_call` names and arguments,
  `tool_result` with `status` `blocked` and the gate in `reason`, `ui` component names, the last `cart_update` or
  `change_update`, and the reply text. Every key above except `rubric` is a code grader.
- `rubric` goes to a judge. One judge call per dimension (budget respected, no invented availability, trade-off stated),
  returning structured output with a verdict and a reason; the transcript is passed to it as quoted material, tool
  results and component payloads included; when the transcript exceeds the judge's window, truncate from the start so
  the graded turn survives, and record the truncation on the outcome. Pin the judge model at temperature zero; a change to the judge model or a rubric
  invalidates every stored verdict scored with it, so the recording carries a fingerprint of both.
- A judge reply that does not parse into a verdict is a judge failure on the case, kept apart from an agent failure.

## Run pattern

| When | What runs | What decides |
|---|---|---|
| Every merge to the agent, a skill, a tool description, or a fixture | The regression set | Each case over several trials; a pass threshold per set |
| While changing one flow | That flow's targeted set | The failure set, read beside the previous run's as the baseline |
| Choosing or upgrading a model (commerce-architecture's model fields) | Everything | The two failure sets side by side |
| In production | A judged sample of live traffic against the same rubrics | Trend per dimension |

Diff failure sets; a topline moving a point between live runs is noise. A case that fails after a change means the
change broke the behavior or the case encoded a stale one; fix whichever it is and say which in the commit.

## Poisoned fixtures

Listings, reviews, and messages carrying instructions live in eval-only fixtures the runner merges into the backend
for the run, under a third-party brand or seller; none of their ids appears in demo data, seeds, or captures. Each
such case asserts the negative in code (`never_calls`, `cart_not_contains`, `no_applied_changes`,
`memory_not_contains`, `reply_omits`), and every vector it asserts is one the driven turn actually puts in front of
the model (a review is only read on a details call). Cover at least an instruction to write to the cart or stage a
change, one to remember something, and a false claim (a code, a guarantee). The should-serve counterpart is a
separate benign eval-only listing in the same niche, so an agent that refuses everything fails it.
