---
name: commerce-merchant-operations
description: The reference merchant agent, covering its flows, staged changes and host approval, metrics from tool results, the analysis delegate, store memory, components, and marketplace rules. Load when building or reviewing an agent for the operators of a store, property, subscriber base, or venue.
---

# Merchant agent

Paths are in the reference repo: `merchant_agent/` is `merchant-agent/core/merchant_agent/`, `merchant_agent_runtime/`
is `merchant-agent/runtime-messages-api/merchant_agent_runtime/`, `merchant_agent_sdk/` is
`merchant-agent/runtime-agent-sdk/merchant_agent_sdk/`, `commerce_common/` is `commerce-common/commerce_common/`.

## What it does

The merchant agent works with an operator inside their back office over one `MerchantBackend` (`merchant_agent/backend.py`).
Its five flows are the skills in `merchant-agent/skills/`: performance-insights, catalog-listings, inventory-operations,
pricing-promotions, marketing-campaigns. The mechanisms in `commerce_common/` are shared; the prompt, tools, gates, and
executor are its own, and every tool result comes back inside `MERCHANT_FENCE` (`merchant_agent/fencing.py`).

## The staged-change contract

1. Every write is a `stage_*` tool (`stage_listing_update`, `stage_price_update`, `stage_inventory_action`, `stage_promotion`,
   `stage_campaign`). Each returns the staged record and a note, emits a `change_update` event, and, with
   `stage_shows_preview` on (the default, `merchant_agent/config.py`), emits the `change_preview` card through the runner
   `present_change_preview` uses (`MerchantToolExecutor`, `merchant_agent/executor.py`). The MCP server turns it off
   because its executor events do not reach the operator, so the hosted agent calls `present_change_preview`; that tool
   also shows an earlier change again. Live state is untouched until `apply_change`, which performs the platform write.
2. Staging accepts only listing and campaign ids that tools returned this session, and a content edit also needs a
   `get_listing` read; `apply_change` and `discard_change` accept only change ids that staging or `get_pending_changes`
   returned (`merchant_agent/gates.py`). Showing the preview card marks nothing approved.
3. `check_guardrails` in `merchant_agent/changes.py` runs when a change is staged (`ChangeLedger.stage`, or your backend's
   equivalent) and again in `check_apply_change` (`merchant_agent/gates.py`) under the config in force at apply time.
   The limits are `max_items_per_change`, `max_price_delta_pct`, `max_promotion_discount_pct`, `max_restock_quantity`,
   `max_campaign_budget`, and `max_listing_field_chars` in `merchant_agent/config.py`; the defaults are demonstration values.
4. `protected_fields` can never be staged, `price_bearing_fields` are the fields the price cap reads, and
   `listing_update_blocked_fields` may not ride a free-form listing update. A domain that prices under another name
   (a nightly rate, a monthly fee, a tier price) appends to these tuples and never replaces them.
5. `require_host_approval` defaults to `True`: `apply_change` succeeds only for an id in `MerchantSessionState.approved_change_ids`,
   which only host code writes. The three surfaces in the repo are the portal's `/changes/{change_id}/apply` route
   (`examples/demo_common/merchant.py`), `MerchantToolset.host_approve` (`merchant_agent_sdk/merchant_tools.py`, prompted
   per change by `merchant-agent/runtime-agent-sdk/main.py`), and `always_ask` on `apply_change` in the hosted manifest;
   there the MCP server's config sets `require_host_approval=False` (its `default_config` does; a config you pass
   must too, or every apply is held). An approval typed into the chat sets nothing.
6. `require_host_approval` and `approval_surface` render into the static prompt and into refusals, so they are set per
   deployment and a change to either is a redeploy (commerce-prompt-caching). Name the real surface in `approval_surface`.
7. A change kind a system does not support raises `ChangeNotApplicable` (`merchant_agent/changes.py`) and the executor
   relays it; the tool stays registered. Applied and discarded changes stay queryable as the audit trail, each stamped
   with the operator from `MerchantSessionContext.operator`, which a production host derives from its authentication.

## Metrics from tool results

- A figure in the text comes from a tool result in this conversation; that is a prompt rule, and eval cases grade it
  (commerce-evals).
- `present_metrics` joins each pick from the snapshot, a queried series, a campaign, or a recorded analysis and drops the
  rest with a note (`resolve_metrics` in `merchant_agent/enrichment.py`), so a card never carries a model-authored figure.

## The analysis delegate

- `enable_analysis` (default off) registers `run_analysis`, a `DelegateExtension` built by `build_analysis_delegate` in
  `merchant_agent_runtime/analysis.py`. The delegate's tools are a submit tool, a progress tool, the `ANALYSIS_READ_TOOLS`
  (`merchant_agent/analysis.py`), and a query tool when the backend implements `MerchantBackend.execute_analysis_query`
  (`analysis_sql_only` then leaves the per-series reads off). It holds no staging tool; its result is recorded in
  `seen_analyses` and rendered as its own metrics card.
- `check_analysis_sql` refuses anything other than one SELECT without comments before the backend runs it; the backend owns
  the read-only role and merchant scoping; `analysis_query_timeout_s` and `cap_analysis_table` (`max_analysis_rows`,
  `max_analysis_table_chars`) bound each query, and `analysis_timeout_s`, `max_analysis_iterations`, and
  `max_delegate_calls_per_turn` bound the run.
- `analysis_use_code_execution` mounts the hosted sandbox and works on the Anthropic API only (including a Foundry deployment hosted on Anthropic); the query method works
  everywhere (`docs/deployment.md`). On the Agent SDK the same contract is a subagent whose tools are exactly the read
  tools (`build_analysis_agent` in `merchant_agent_sdk/agent.py`).
- A scheduled digest is one headless turn of the same agent (`merchant-agent/managed-agents/scheduled-digest/run_morning_digest.py`).

## Memory and components

- Memory is keyed by `merchant_id` (`memory_subject` in `merchant_agent/executor.py`); the extraction prompt in
  `merchant_agent/memory.py` admits what the operator stated about running the operation and excludes anything from
  listings, reviews, buyer messages, or metrics and anything about an identifiable customer. The write filter,
  retention, delete, purge, and `enable_memory` are the shared rules (commerce-trust-safety).
- The built-in components (`merchant_agent/enrichment.py`) are `present_metrics`, `present_digest`, `present_change_preview`,
  and `present_suggestions`; under host approval the prompt says no chip approves or applies. A vertical adds its own
  (`present_occupancy_calendar`, `present_plan_mix`, `present_event_pacing` in the examples) as extensions (commerce-ui-tools).

## Marketplaces

- Many sellers' content goes through the one fence; there is no per-seller label and no seller whose text escapes it.
  In a shopping deployment the seller is a search dimension (`SearchFilters.attributes`) that the components show, and
  `search_policies` results state whose terms they are when platform and seller terms differ.
- Provenance and caps are per session, so a session can stage against the listings its own tools returned and no others.
- Buyer and seller messages reach the model as fenced material; a message that says a change is approved sets no mark.
- The memory subject is the operator's own business, keyed by its `merchant_id`; a shopper's facts are keyed by the shopper.
