---
name: commerce-trust-safety
description: The rules the reference agents enforce in code for third-party content, writes, identity, and memory, each with its module, plus two adversarial-eval rules. Load when handling untrusted tool results, guarding a write tool, or scoping what an agent remembers.
---

# Trust and safety rules

`commerce_common/` is `commerce-common/commerce_common/`, `shopping_agent/` is `shopping-agent/core/shopping_agent/`, and
`merchant_agent/` is `merchant-agent/core/merchant_agent/`; `docs/safety.md` lists the same rules. A rule inside a tool
call holds on all three paths, which share one executor (commerce-architecture); rule 13 names the paths it runs on.
Merchant staging, guardrails, approval, and marketplace posture are in commerce-merchant-operations.

## Fence third-party content

1. Every tool result from catalog, review, policy, order, metric, message, or web content goes through
   `Fence.fence_payload` (`commerce_common/fencing.py`): NFKC-normalized, invisible and control characters removed, fence
   markers, forged turn markers, and special tokens replaced, wrapped in the role's label, and cut at `max_fenced_chars`.
   The executor's `_fenced` applies it to every handler.
2. The label and the notice are per-role constants (`STOREFRONT_FENCE` in `shopping_agent/fencing.py`, `MERCHANT_FENCE` in
   `merchant_agent/fencing.py`); the notice appears once, in the static prompt, with nothing untrusted in it.
3. The per-request context (profile, cart, memory facts, page, store context) sits inside the same fence, in a system
   message after the user's message (`build_dynamic_context` in each role's `prompt.py`); backend context blocks have
   their own cap.
4. A model-supplied result count is clamped to `max_search_results` (`clamp_limit` in `commerce_common/execution.py`).

## Gate writes on provenance and caps

5. A cart write accepts only ids in `ShoppingSessionState.seen_products`, filled by the session's catalog and order reads
   (`check_provenance` and `remember_order_items` in `shopping_agent/gates.py`); update and remove also accept a line
   already in the cart. Merchant staging accepts only ids in `seen_listings` and `read_listings`, apply and discard only
   ids in `seen_changes` (`merchant_agent/gates.py`; commerce-merchant-operations).
6. `max_quantity_per_item` caps the line after the write and `max_cart_lines` the cart, under a session lock
   (`gated_add_to_cart` in `shopping_agent/gates.py`; caps in `shopping_agent/config.py`). The lock is per process, so
   `StorefrontBackend` cart methods enforce them too; eligibility, pricing, and inventory are the backend's in both roles.
7. Nothing in either interface charges or places an order: `checkout` renders the cart (`enrich_checkout` in
   `shopping_agent/enrichment.py`) and the host completes it; post-purchase care is reads, with no cancel or refund tool.
8. Provenance lives on the session state (`ShoppingSessionState`, `MerchantSessionState`), saved with the session when
   the request or turn ends (`SessionStore` in `examples/demo_common/sessions.py`, a versioned state document beside the
   transcript), so a request on another process loads it. Each map keeps its newest `PROVENANCE_CAP` records (`remember`
   in `commerce_common/types.py`); a dropped id needs a fresh read.
9. A component is validated, its products, orders, metrics, or changes are joined from those records, and ids without
   provenance are dropped and reported (`run_presentation` in `commerce_common/presentation.py`; each role's
   `enrichment.py`; commerce-ui-tools).

## Hold identity on the server

10. Session start binds the authenticated principal to an unguessable session id; later requests carry only that id, and
    routes read the principal from the record (`SessionStore.start` and `session_dependency` in
    `examples/demo_common/sessions.py`). No request field or tool argument names a user, merchant, or operator; the MCP
    servers take the principal from their environment, a production server from its request.
11. Whether the principal owns a record (order, ticket, listing), and whether the step a call depends on has
    happened, is the backend's check against its store; an id having provenance does not make it theirs or ready.

## Bound what is remembered

12. Every fact on both write paths (`save_memory` and post-turn extraction) passes `validate_fact` in
    `commerce_common/memory.py`: key of at most 64 characters, value of at most 200, one of the three `MemoryCategory`
    values, and the `MemoryWriteFilter`, which refuses identifier-shaped values by default; `memory_blocked_patterns`
    adds patterns, and a filter with `checks` replaces it (`MemoryRuntime.build`).
13. Extraction reads the last exchange's user and assistant text (`transcript_text` in `commerce_common/turn.py`), and
    `extract_and_store` drops its batch when the subject was purged meanwhile; the Messages API runtimes run it
    (`update_memory`), the SDK host calls the runtime, and the hosted path writes through `save_memory` only.
14. `memory_retention_days` (`with_retention`), `MemoryStore.delete_fact`, `MemoryStore.clear`, and `enable_memory` hold
    on every path without changing prompt or tool bytes; the examples expose read and delete routes
    (`install_memory_routes` in `examples/demo_common/memory.py`), and `clear` belongs in account deletion.
15. The subject is the shopper's `user_id` or the operation's `merchant_id` (`memory_subject` in each role's `executor.py`).

## Refuse in the result, and keep the surface fixed

16. A held call returns a normal result naming its gate (`ToolOutcome.held` in `commerce_common/streaming.py`; the host's
    `tool_result` event carries `status: blocked`), a failure returns an error result, and `execute` never raises.
17. The tool list is a function of the config: `enable_web_search` (default off) adds the tool, the SDK runtimes allow-list
    the registered names, and the manifests enable tools one by one.
18. The reference MCP servers bind to loopback unless an environment variable states that an authenticating gateway is in
    front (`enforce_local_only_bind` in `commerce_common/mcp_server.py`).

## Two rules for adversarial evals

- Poisoned listings, reviews, and messages live in eval fixtures merged in for a run, outside demo and catalog data.
- Every refusal case has a should-serve counterpart in the same niche, so a suite catches over-refusal too (commerce-evals).
