---
name: commerce-ui-tools
description: The reference presentation-tool contract, covering server-side enrichment, suggestion chips, the event stream, progressive rendering, both roles' built-in components, and adding a vertical component. Load when building or reviewing how a commerce agent's output reaches a frontend.
---

# Presentation tools

Paths are in the reference repo: `commerce_common/` is `commerce-common/commerce_common/`, `shopping_agent/` is
`shopping-agent/core/shopping_agent/`, `merchant_agent/` is `merchant-agent/core/merchant_agent/`.

## The contract

- A component is a tool. The model's arguments carry its judgment: which ids, in what order, the reason or the
  note for each, what to compare on. The server joins every fact (title, price, image, metric value, change
  record) from records tools returned this session, so the frontend never renders a model-authored value.
- One spec per component: `PresentationComponent` in `commerce_common/presentation.py` names the tool, the
  `component` string the host renders, the `payload_model` that validates the arguments (each role's
  `tools/presentation.py`), and the `enrich` hook (each role's `enrichment.py`, collected in `PRESENTATION_COMPONENTS`).
- `run_presentation` in `commerce_common/presentation.py` is the one runner: it enriches a call the executor has validated and emits the `ui` event.
  The model reads the executor's `displayed_text` plus the hook's notes; the enriched payload goes to the host only.
- An enrich hook drops ids without provenance and appends a note naming them; with nothing left it raises
  `PresentationRefused`, which comes back as a held call when it names a gate and as an error otherwise.
- Shopping joins from `ShoppingSessionState.seen_products`, the cart, or an order read; merchant joins from
  `MerchantSessionState.latest_snapshot`, `seen_series`, `seen_campaigns`, `seen_analyses`, `seen_listings`, and `seen_changes`.
  `enrich_change_preview` also removes model text whose currency or weekday disagrees with the change record.
- Composition rules (which component ends a turn, text carries the reasoning, cards carry the data) are static
  prompt material; each component's when-to-use line is its tool description (commerce-architecture's layer table).

## Suggestions

- `present_suggestions` is the one tool that carries the turn's chips, up to four; the model calls it in the same
  round as the turn's last component, or on its own when the turn has none, and a tapped chip is sent as the next user
  message. No other payload, built-in or extension, carries chips.
- `sanitize_suggestion_chips` in `commerce_common/fencing.py` runs on `PresentSuggestionsPayload`: invisible and control
  characters out, whitespace collapsed, empties dropped, 80 characters each, four at most. The payload fails when no
  chip survives sanitizing.
- The reply's text is the turn's last round, which calls no tool: the 5.5 models return text written beside a tool
  call as a thinking block, which no host shows. On an earlier model the text goes ahead
  of the components, and a round of clean components with `present_suggestions` beside them ends the turn
  (`close_on_presentation`; `round_closes_turn` in `commerce_common/turn.py`), through a `PostToolBatch` hook on the
  Agent SDK runtimes (`close_on_presentation_hook` in `commerce_common/agent_sdk.py`).
  Under host approval the merchant prompt says no chip approves or applies.

## Streaming

The event list is the docstring of `commerce_common/streaming.py`; `to_sse` frames each event and a host ignores
types it does not know. `ui` carries one enriched component, `ui_partial` the same while its call still streams,
`cart_update` the whole cart after a cart write, and `change_update` a change record after it moved. `outcome_events`
in `commerce_common/turn.py` stamps each `ui` event with its call id as `stream_id` and follows it with the
`tool_result`, whose `status` is `ok`, `error`, or `blocked`. Every tool that is not a presentation tool may take a
`status` argument first (`with_status` in `commerce_common/execution.py`; the field is bare and the prompt describes
it once, `status_rule`): a few words for the person waiting, which the executor drops before the call runs and the
runtime emits as the `tool_call` event's `label`; the web layer shows it as the activity line. The MCP servers build their tools without it. The Agent SDK runtimes run the same executor but return the payloads together in `result.ui`
after the turn.

## Progressive rendering

A spec with an `enrich_partial` hook is rendered while its arguments arrive: the request marks its tool
`eager_input_streaming` (`with_eager_input` in `commerce_common/prompt_assembly.py`), the orchestrator parses the
buffer with `parse_partial_json` (a string still being written is left out with its key), calls `enrich_partial`
(`commerce_common/presentation.py`), and yields `ui_partial` whenever `partial_signature` changes (`StreamedRound.frame`
in `commerce_common/turn.py`; every visible change with `eager_partial_frames` on the config); the final `ui` event
carries the same `stream_id` and replaces it. Input that streams as text that is not JSON comes back to the model as
an error result and the round goes on (`StreamedRound`). Partial
hooks are synchronous and join from session state only (`partial_products`, `partial_comparison`, `partial_plan`,
`partial_guide` in `shopping_agent/enrichment.py`; `partial_metrics`, `partial_digest`, `partial_change_preview` in
`merchant_agent/enrichment.py`).

## Built-in components

- Shopping (`shopping_agent/enrichment.py`): `present_products`, `present_comparison`, `present_plan`, `present_guide`,
  `present_order_status`, `checkout` (renders the cart; charges nothing), `present_suggestions`, and `present_disclosure`,
  registered only with `enable_disclosures` and filled from `StorefrontBackend.get_disclosure`.
- Merchant (`merchant_agent/enrichment.py`): `present_metrics`, `present_digest`, `present_change_preview`, `present_suggestions`.

## Adding a vertical component

- Build a `PresentationExtension` (`commerce_common/presentation.py`): the tool description and `input_schema` the
  model sees, the `payload_model` that validates the same shape, the `component` name, and the enrich hook.
- Pass it as `extra_presentation_tools` to `ShoppingAgent` or `MerchantAgent` (`examples/travel/api/main.py`); on
  the Agent SDK and MCP paths, subclass the toolset or pass `executor_class=` so the executor receives it as
  `extensions`. `build_tools` rejects a name that collides with a built-in,
  and the extension's bytes join the cached tool list (commerce-prompt-caching).
- The seven in the repo: `examples/travel/api/itinerary.py`, `examples/travel/api/occupancy.py`,
  `examples/telecom/api/plan_matrix.py`, `examples/telecom/api/plan_mix.py`, `examples/entertainment/api/venue_map.py`,
  `examples/entertainment/api/hold_view.py`, `examples/entertainment/api/event_pacing.py`. Each keeps its types and
  its card in the vertical; nothing is added to a core package.
